Build a minimum viable eval
Ask five engineers which Claude model handles a task best, and you'll get five opinions. An eval gives you a number instead, and a useful one can start small. This lesson builds a small eval for Meridian, a fictional engineering consultancy.
The demo in this video was recorded in August 2026. It ran on Claude Haiku 4.5, Claude Sonnet 5, and Claude Opus 5. Results will differ on newer models. Each lesson's demo is a separate eval run, so its scores and costs won't match those in other lessons.
An eval is a test that models take. It has three parts: realistic inputs, the answer you expect for each, and a way to grade what each model returns. Each model runs your prompt on every input. An input together with its expected answer makes a case, and grading every case gives you a score.
Meridian's extraction prompt pulls three fields out of each monthly project report: the project ID and the schedule status, which are short values, and the top risk, which is a sentence.
Building an eval is like giving an exam, with you as the teacher and the models as the students.
| The exam | The eval |
|---|---|
| The teacher writes the exam and its answer key before anyone takes it. | You write the expected answers before any model runs. |
| A scoring machine grades the multiple-choice section from the key. | Code compares a field with its expected answer. |
| The essay question goes to a teaching assistant with a grading guide. | A sentence goes to an LLM judge with a rubric. |
| The teacher grades a few essays before trusting the assistant with the rest. | You hand-grade a sample. |
An LLM judge is a second model that checks an answer and decides whether it's right. Anything that grades an answer is called a grader, whether it's code, a model, or a person. You'll build Meridian's eval in six steps:
- Choose a grader for each field
- Design the set of cases
- Write down the expected answers
- Set up the LLM judge for the top risk
- Run the models and grade their answers
- Hand-grade a sample before you trust the judge
Choose a grader for each field
There are three ways to grade an answer. The rule is to pick the quickest method that's also reliable and scales(opens in new tab).
- Code-based grading. Your code checks that an answer matches its expected answer exactly, or that it contains a key phrase. It's the quickest and most reliable way, and it scales to any number of cases.
- LLM judge. The judge fits answers where two different sentences can both be right. It's also quick, flexible, and scalable.
- Human grading. A person reads each answer, which gives the best quality but is slow and costly, so it comes last. People are still the right graders for specialized, high-stakes work and for answers that come down to judgment.
Use code for every field it can check exactly, and give the judge only what's left. Here's how that plays out for Meridian's three fields on one of its cases, report r032.
| Field | Expected answer in r032 | Grader, and why |
|---|---|---|
project_id | MER-2524 | Code, with an exact match, because an ID is either right or wrong |
schedule_status | delayed | Code, with an exact match, because the field can only be on_track, at_risk, or delayed |
top_risk | Utility relocation by the gas company is running four weeks behind their committed schedule. | The judge, because there are many ways to put the same risk into words |
When a report names no risk, though, the expected top_risk answer is null, JSON's empty value. Code can check that with an exact match.
Design the set of cases
Four rules shape the whole set of cases. They build on the eval design principles(opens in new tab) in the docs.
- Make cases task-specific. Build them from your own real reports, because sample data only shows how a model does on samples.
- Automate the grading. You'll run the set again and again, so the everyday grading has to work without a person.
- Favor volume over polish. For the same effort, many cases graded automatically tell you more than a few graded carefully by hand.
- Stratify your edge cases. An edge case is an unusual input that production still sends, such as a scanned report. Give each kind about the share of cases it has in production, so if scanned reports are 5% of what arrives, make them about 5% of the set.
Above all, the mix of cases should look like what production sends you. Teams often take volume to mean hundreds of cases, but a set of 20 to 50 simple ones is a great start(opens in new tab).
Meridian settled on 50 cases. Thirty are typical reports, 10 cover several projects, and 10 are missing-risk cases, which means reports with no risk section. Both unusual kinds reach Meridian often enough that it wants them covered.
Write down the expected answers
Cases whose expected answers a person has written down are called a labeled set. Write each expected answer yourself, from the report, before any model runs. The code grader compares the models' answers against them.
Meridian keeps its labeled set in one file, golden.json, with one record for each case. A record holds the case's id, its category, and the expected answer for each field. The category is typical, multi_project, or missing_risk.
Set up the LLM judge for the top risk
The top_risk field holds a sentence. Code can't tell whether two different sentences name the same risk, so this field goes to the judge. It's the essay question, and like the teaching assistant, the judge needs a grading guide.
That guide is a rubric, a written set of rules for what counts as correct and what counts as incorrect. It should be detailed and clear(opens in new tab).
The judge's prompt holds the report, the answer, and the rubric. Each goes in its own XML tags(opens in new tab), so the judge is less likely to mix them up. Your expected answer isn't in the prompt, because the judge decides from the report itself. That way an answer doesn't lose credit just for wording the risk differently from you. Keep your expected answer anyway, since it's your record of the right answer when you grade a sample by hand.
The judge's decision on one answer is called its verdict. A verdict is only useful if it comes back in a shape your code can count. Structured outputs(opens in new tab) give you that. You send a JSON schema with the request, and the response has to match it. A JSON schema describes which fields the JSON may hold and what can go in each one.
Meridian's schema has two fields, explanation and verdict. The verdict must be correct, incorrect, or unknown. The explanation is a short account of why the judge decided as it did, so it's what you read when you want to know what went wrong with an answer.
The value that matters most is unknown. It gives the judge a way out(opens in new tab), an option to say it can't tell. Without it, the judge has to guess between the other two whenever it isn't sure.
Run the models and grade their answers
Before anything can be graded, you need answers. Run your prompt on every case with each model you're testing, and save every answer to a file. Meridian ran its extraction prompt on all 50 cases with Claude Haiku 4.5, Claude Sonnet 5, and Claude Opus 5.
Test the judge once, on cases code can also grade, to see whether the two graders agree. Meridian's first judge run took only the 10 missing-risk cases, which came to 30 answers across the three models. Their expected answer is null, so code could grade them too. Save each verdict next to its answer, so you can check the judge by hand later.
| Model | Correct | Incorrect | Unknown | Agrees with code grader |
|---|---|---|---|---|
| Haiku 4.5 | 5 | 5 | 0 | 10/10 |
| Sonnet 5 | 10 | 0 | 0 | 10/10 |
| Opus 5 | 10 | 0 | 0 | 10/10 |
The judge's first run, on the 10 missing-risk cases, where code could grade too.
For reports with no risk section, Meridian now has a number for each model where it used to have opinions.
Haiku 4.5's five incorrect answers are all the same kind of mistake, and case r045 shows one.
| In case r045 | Text |
|---|---|
| What the report says about a county permit renewal | "the team does not anticipate any issues with the renewal." |
| Haiku 4.5's answer | "County permit renewal window opens next quarter and could impact project continuity if not completed timely." |
| The judge's explanation | "The answer converts this explicitly-reassuring routine note into a top risk, which the rubric says is incorrect. The correct answer would have been null." |
The judge's explanation names the kind of mistake the answer made. That mistake comes from the extraction prompt, which never says what to do when a report names no risk.
Hand-grade a sample before you trust the judge
The judge agreed with code on all 30 answers, but code could check those anyway. The judge's real job is grading free text, where code can't help. Before you give it that job, test that it's reliable(opens in new tab). Two practices help.
- Grade a sample yourself. Grade a handful of saved answers by hand and compare your grades with the judge's verdicts, because a judge should agree closely with human experts(opens in new tab). Where you and the judge disagree, make the rubric clearer and run it again.
- Use a judge that didn't write the answers. It's generally best to grade with a different model from the one that wrote the output(opens in new tab).
The bottom line
- Grade with code where an exact check works, with a judge where two different sentences can both be right, and with people where it comes down to judgment.
- Write the expected answers down before any model runs, and build a set of cases that looks like production.
- Give the judge a rubric, a schema its verdict has to match, and the option to say
unknown. - Grade a sample of the judge's work by hand before you trust it.