Claude Academy
Explore
Resources
Search
Loading
Explore
Resources
Courses
Quiz 1 of 1 · Introduction to evals
Course quiz
Academy
/
Courses
/
Introduction to evals
Introduction to evals
Course quiz
Quiz
10 min
Loading
Previous lesson
Evals in production: CI, batch, and drift
Up next
Completion badge
Quiz 1 of 1 · Introduction to evals
Course quiz
Before launch
When to use what model
Build a minimum viable eval
Iterate the prompt before you upgrade the model
After launch
Evals in production: CI, batch, and drift
Quiz and next steps
Course quiz
Quiz
Completion badge